# shopping-agent/managed-agents

The shopping agent as an Anthropic-hosted agent on the
[Managed Agents API](https://platform.claude.com/docs/en/managed-agents/overview) (beta).
The platform runs the loop and holds the session; the skills, prompt, and tool contracts
are the repo's; your commerce data stays behind an MCP server you host. The agent sees
what that server returns per call and nothing else.

```
your app  ──user.message──►  hosted agent (agent.yaml: model and effort, system.md, skills)
          ◄──agent.message, agent.custom_tool_use──┘        │ MCP over HTTPS, credential from a vault
                                                            ▼
                                   your infrastructure: storefront-mcp-server -> StorefrontBackend
```

| Path | Contents |
|---|---|
| `shopping-agent/agent.yaml` | The manifest: 5 skills, 13 storefront tools, 7 presentation tools |
| `shopping-agent/system.md` | The system prompt, derived from `shopping_agent.prompt.build_static_system`; its header lists what differs |
| [`storefront-mcp-server/`](storefront-mcp-server/) | The reference MCP server over a `StorefrontBackend`; the part you replace |
| `../../scripts/deploy_managed_agent.sh` | Resolves the manifest (`commerce_common.manifest`) and posts it; dry run by default |

## Quick start

```bash
scripts/deploy_managed_agent.sh shopping-agent/managed-agents/shopping-agent     # print the /v1/agents body

python shopping-agent/managed-agents/storefront-mcp-server/storefront_mcp_server.py
# Serves 127.0.0.1:8200/mcp; reach it through an HTTPS tunnel or your gateway (see its README).

export ANTHROPIC_API_KEY=<API_KEY>
export STOREFRONT_MCP_URL=https://<YOUR_HOST>/mcp
scripts/deploy_managed_agent.sh shopping-agent/managed-agents/shopping-agent --live
```

The live deploy uploads the five skills, creates the agent, and prints its id. Sessions
need an environment and a vault holding the MCP server's credential; the platform matches
the vault entry to the manifest's server by URL.

```bash
H=(-H "content-type: application/json" -H "x-api-key: $ANTHROPIC_API_KEY"
   -H "anthropic-version: 2023-06-01" -H "anthropic-beta: managed-agents-2026-04-01")
curl -sS https://api.anthropic.com/v1/environments "${H[@]}" -d '{"name": "commerce",
  "config": {"type": "cloud", "networking": {"type": "limited", "allow_mcp_servers": true,
             "allowed_hosts": ["<YOUR_HOST>"]}}}'
curl -sS https://api.anthropic.com/v1/sessions "${H[@]}" -d '{"agent": "<AGENT_ID>",
  "environment_id": "<ENVIRONMENT_ID>", "vault_ids": ["<VAULT_ID>"]}'
```

Then post `user.message` events to the session and read its event stream.

## What your application handles

- `agent.message`: assistant text; render it as chat.
- `agent.custom_tool_use`: a presentation tool call. Validate the payload against
  `shopping_agent/tools/presentation.py`, fill in titles, prices, and order data by id from
  your own systems (`shopping_agent/enrichment.py` is the reference join), render it, and
  reply with a `user.custom_tool_result`. Every call, `present_suggestions` included, needs
  a reply or the session waits. The reply's text arrives as the `agent.message` after the
  chips' result.
- `session.status_idle` with `stop_reason: requires_action`: a write is waiting for
  confirmation; show your UI and reply with a `user.tool_confirmation`.

## Tool permissions

The MCP toolset is deny-by-default: a tool the server adds is unusable until it is enabled
in the manifest. Reads run without confirmation; writes pause the session (`always_ask`),
and the server enforces provenance and caps whichever policy the manifest sets.

- **Storefront tools** (from the `storefront` MCP server): `search_products`, `get_product_details`, `get_cart`, `add_to_cart`, `update_cart_item`, `remove_from_cart`, `get_preferences`, `save_memory`, `recall_memories`, `get_orders`, `get_order_status`, `search_policies`, `get_fulfillment_options`.
- **Presentation tools** (custom tools your app executes): `present_products`, `present_comparison`, `present_plan`, `present_guide`, `present_order_status`, `checkout`, `present_suggestions`.

Of the built-in agent tools only `read` is enabled; the platform loads skill bodies with it.

## Keeping the manifest in sync

The manifest references `../../skills/`, so skill edits reach the next deploy. `system.md`
is derived from `shopping_agent.prompt` and the custom tools in `agent.yaml` from
`shopping_agent.tools.registry`; `scripts/check.py` compares both, and the tool lists above,
with their sources. The MCP server reads its descriptions from the registry at startup.

What the server enforces is in [`docs/safety.md`](../../docs/safety.md); its README's
identity section is the change a production deployment makes.
